# Jira Cloud REST API — Endpoint Reference

All requests go to `${JIRA_BASE}` (your site, e.g. `https://your-domain.atlassian.net`) with:

```
Authorization: Basic <base64(email:api_token)>      # curl -u handles this for you
Accept: application/json
Content-Type: application/json                      # on any request with a body
```

Platform API is under `/rest/api/3/`; Agile API is under `/rest/agile/1.0/`. Official docs:
`https://developer.atlassian.com/cloud/jira/platform/rest/v3/` and
`https://developer.atlassian.com/cloud/jira/software/rest/`.

## Table of contents

- [Myself & users](#myself--users)
- [JQL search](#jql-search)
- [Issues](#issues)
- [Issue fields & ADF](#issue-fields--adf)
- [Comments](#comments)
- [Transitions & workflows](#transitions--workflows)
- [Attachments](#attachments)
- [Issue links & remote links](#issue-links--remote-links)
- [Worklogs](#worklogs)
- [Projects](#projects)
- [Versions & components](#versions--components)
- [Boards, sprints, epics (Agile)](#boards-sprints-epics-agile)
- [Filters & dashboards](#filters--dashboards)
- [Permissions & groups](#permissions--groups)
- [Webhooks](#webhooks)
- [JQL reference](#jql-reference)

---

## Myself & users

- **`GET /rest/api/3/myself`** — The authenticated user. Good sanity check.
- **`GET /rest/api/3/user`** — One user. Param: `accountId`.
- **`GET /rest/api/3/user/search`** — Params: `query` (matches name/email), `maxResults`.
- **`GET /rest/api/3/user/assignable/search`** — Users who can be assigned. Params: `query`, `project` or `issueKey`.
- **`GET /rest/api/3/user/assignable/multiProjectSearch`** — Params: `query`, `projectKeys`.
- **`GET /rest/api/3/user/picker`** — Typeahead for @-mentions. Param: `query`.
- **`GET /rest/api/3/users/search`** — All users (paged with `startAt`/`maxResults`).
- **`GET /rest/api/3/groupuserpicker`** — Users + groups. Param: `query`.

Users are identified by **`accountId`** everywhere. Jira Cloud hides emails unless the user has made
them public; don't rely on `emailAddress` being present.

## JQL search

- **`GET/POST /rest/api/3/search/jql`** — Enhanced JQL search, the only supported search. POST body: `{"jql","fields":[...],"maxResults","nextPageToken","expand","properties":[...],"fieldsByKeys","reconcileIssues":[...]}`. `expand` is a comma-delimited *string*, not an array. `fields` defaults to `id` only — always pass it. `jql` must be bounded (≥1 filter clause). `maxResults` default 50, up to 5000 when only `id`/`key` is requested. Response: `{issues, isLast, nextPageToken}` — pass `nextPageToken` back to continue; it's absent on the last page. No total count.
- **`GET/POST /rest/api/3/search`** — **Removed**, returns `410 Gone` (CHANGE-2046). Same for `/rest/api/3/search/id`. Migrate to `/search/jql`.
- **`POST /rest/api/3/search/approximate-count`** — Fast approximate count for a JQL. Body: `{"jql"}`. Response: `{"count"}`. Useful since `/search/jql` doesn't return a total.
- **`POST /rest/api/3/jql/parse`** — Validate + show parsed structure. Body: `{"queries":["..."]}`.
- **`GET /rest/api/3/jql/autocompletedata`** — JQL fields, functions, and reserved words for autocomplete.
- **`GET /rest/api/3/jql/autocompletedata/suggestions`** — Field value suggestions. Params: `fieldName`, `fieldValue`.

`fields` in the search body controls what's returned. Use `"*all"` (slow), `"*navigable"`, or an
explicit list. `expand` can include `changelog`,
`renderedFields`, `names`, `schema`, `transitions`, `editmeta`.

## Issues

- **`GET /rest/api/3/issue/{keyOrId}`** — One issue. Params: `fields`, `expand`, `properties`.
- **`POST /rest/api/3/issue`** — Create. Body: `{"fields":{"project":{"key"},"issuetype":{"name"|"id"},"summary","description":<ADF>,"priority":{"name"},"labels":[],"assignee":{"accountId"},"components":[{"name"}],"fixVersions":[{"name"}],"parent":{"key"},"customfield_NNNNN":...}}`. Returns `{key,id,self}`.
- **`PUT /rest/api/3/issue/{keyOrId}`** — Update. Body: `{"fields":{...}}` (set) and/or `{"update":{"labels":[{"add":"x"},{"remove":"y"}]}}` (operations). `204` on success.
- **`DELETE /rest/api/3/issue/{keyOrId}`** — Delete. Param: `deleteSubtasks=true` if it has subtasks.
- **`POST /rest/api/3/issue/bulk`** — Bulk create. Body: `{"issueUpdates":[{"fields":{...}}, ...]}`. Up to 50.
- **`PUT /rest/api/3/issue/{keyOrId}/assignee`** — Assign. Body: `{"accountId":"..."}` or `{"accountId":null}` (unassign) or `{"accountId":"-1"}` (auto).
- **`GET/POST/DELETE /rest/api/3/issue/{keyOrId}/watchers`** — Watchers. POST body is a bare JSON string: `"accountId"`. DELETE has no body — pass `?accountId=...` as a query param.
- **`GET/POST/DELETE /rest/api/3/issue/{keyOrId}/votes`** — Vote on / unvote.
- **`GET /rest/api/3/issue/{keyOrId}/changelog`** — History (paged). Alternative to `expand=changelog`.
- **`GET /rest/api/3/issue/{keyOrId}/editmeta`** — Fields editable on this issue (respects screen config).
- **`GET /rest/api/3/issue/createmeta/{projectKey}/issuetypes`** — Issue types available in a project. Paginated; array under `.issueTypes`.
- **`GET /rest/api/3/issue/createmeta/{projectKey}/issuetypes/{typeId}`** — Required/available fields for that type, read this before create. Paginated; array under `.fields`. Each entry: `{key, name, required, schema, allowedValues}`.
- **`GET /rest/api/3/issue/{keyOrId}/properties`** — List entity properties (arbitrary JSON attached to the issue).
- **`GET/PUT/DELETE /rest/api/3/issue/{keyOrId}/properties/{key}`** — One property.
- **`PUT /rest/api/3/issue/archive`** — Archive issues. Body: `{"issueIdsOrKeys":["PROJ-1"]}`. Premium feature.

## Issue fields & ADF

- **`GET /rest/api/3/field`** — All fields (system + custom) with `id`, `key`, `name`, `schema`. Custom fields are `customfield_NNNNN`.
- **`GET /rest/api/3/field/search`** — Search fields. Params: `query`, `type` (`custom`/`system`), `orderBy`.
- **`GET /rest/api/3/field/{fieldId}/context`** — Field contexts (which projects/issue types a custom field applies to).
- **`GET /rest/api/3/field/{fieldId}/context/{contextId}/option`** — Options for a select-list custom field (per context — get the `contextId` from the call above).
- **`GET /rest/api/3/issuetype`** — All issue types.
- **`GET /rest/api/3/priority/search`** — Priorities (paged; list-all endpoint is deprecated).
- **`GET /rest/api/3/resolution/search`** — Resolutions (paged; list-all endpoint is deprecated).
- **`GET /rest/api/3/status`** — All statuses. `/rest/api/3/status/{idOrName}` for one.
- **`GET /rest/api/3/statuscategory`** — `To Do` / `In Progress` / `Done` rollups.
- **`GET /rest/api/3/label`** — All labels (paged).

**Atlassian Document Format (ADF).** `description` and comment bodies are ADF, a JSON tree:

```json
{"type": "doc", "version": 1, "content": [
  {"type": "paragraph", "content": [
    {"type": "text", "text": "Plain text "},
    {"type": "text", "text": "bold", "marks": [{"type": "strong"}]},
    {"type": "text", "text": ", see "},
    {"type": "text", "text": "PROJ-99", "marks": [{"type": "link", "attrs": {"href": "https://..."}}]}
  ]},
  {"type": "bulletList", "content": [
    {"type": "listItem", "content": [{"type": "paragraph", "content": [{"type": "text", "text": "item"}]}]}
  ]},
  {"type": "codeBlock", "attrs": {"language": "python"}, "content": [{"type": "text", "text": "print(1)"}]}
]}
```

Common block nodes: `paragraph`, `heading` (attrs `{level:1..6}`), `bulletList`, `orderedList`,
`listItem`, `codeBlock`, `blockquote`, `rule`, `table`/`tableRow`/`tableCell`, `mediaSingle`,
`panel` (attrs `{panelType:"info"|"note"|"warning"|"error"|"success"}`). Inline marks: `strong`,
`em`, `code`, `strike`, `underline`, `link`, `textColor`. Mention a user with
`{"type":"mention","attrs":{"id":"<accountId>"}}`.

To read ADF as something human-legible, request `expand=renderedFields` to get HTML, or walk the
tree and concatenate `text` nodes.

## Comments

- **`GET /rest/api/3/issue/{keyOrId}/comment`** — List (paged, under `.comments`). Params: `orderBy` (`created`/`-created`), `expand=renderedBody`.
- **`POST /rest/api/3/issue/{keyOrId}/comment`** — Add. Body: `{"body":<ADF>, "visibility":{"type":"role","value":"Developers"}}`.
- **`GET/PUT/DELETE /rest/api/3/issue/{keyOrId}/comment/{id}`** — One comment.
- **`POST /rest/api/3/comment/list`** — Bulk-fetch by IDs. Body: `{"ids":[...]}`.

## Transitions & workflows

- **`GET /rest/api/3/issue/{keyOrId}/transitions`** — Valid transitions **from the current status**. Param: `expand=transitions.fields` to see which fields each transition requires.
- **`POST /rest/api/3/issue/{keyOrId}/transitions`** — Perform. Body: `{"transition":{"id":"31"},"fields":{"resolution":{"name":"Done"}},"update":{"comment":[{"add":{"body":<ADF>}}]}}`. `204` on success.
- **`GET /rest/api/3/workflows/search`** — Workflow definitions.
- **`GET /rest/api/3/workflowscheme/project`** — Which scheme a project uses. Param: `projectId`.

## Attachments

- **`POST /rest/api/3/issue/{keyOrId}/attachments`** — Upload. `Content-Type: multipart/form-data`, field name `file`, header `X-Atlassian-Token: no-check` (required — disables XSRF check). `curl -F "file=@-;filename=screenshot.png;type=image/png" -H "X-Atlassian-Token: no-check" URL < path.png`. Send the file on stdin with a plain name you typed and its `type` (`application/octet-stream` if unsure), never as `file=@NAME` or with the original name in `filename=`: curl reads `,`, `;` and `"` in a name as more files and options. For a file someone else named, get the path into `$f` (`find DIR -type f`, which skips symlinks) and use `< "$f"`.
- **`GET/DELETE /rest/api/3/attachment/{id}`** — Metadata / delete.
- **`GET /rest/api/3/attachment/content/{id}`** — Download the raw bytes (303 redirect — use `-L`).
- **`GET /rest/api/3/attachment/thumbnail/{id}`** — Thumbnail (images only).
- **`GET /rest/api/3/attachment/meta`** — Global attachment settings (max size, enabled).

## Issue links & remote links

- **`GET /rest/api/3/issueLinkType`** — Available link types (`Blocks`, `Cloners`, `Duplicate`, `Relates`, custom).
- **`POST /rest/api/3/issueLink`** — Create. Body: `{"type":{"name":"Blocks"},"inwardIssue":{"key"},"outwardIssue":{"key"},"comment":{"body":<ADF>}}`.
- **`GET/DELETE /rest/api/3/issueLink/{id}`** — One link.
- **`GET/POST /rest/api/3/issue/{keyOrId}/remotelink`** — External web links. POST body: `{"object":{"url","title","summary","icon":{"url16x16"}}}`.
- **`GET/PUT/DELETE /rest/api/3/issue/{keyOrId}/remotelink/{id}`** — One remote link.

## Worklogs

- **`GET/POST /rest/api/3/issue/{keyOrId}/worklog`** — List / log time. POST body: `{"timeSpent":"3h 30m","started":"2025-06-01T10:00:00.000+0000","comment":<ADF>}`. Or `timeSpentSeconds`.
- **`GET/PUT/DELETE /rest/api/3/issue/{keyOrId}/worklog/{id}`** — One worklog.
- **`GET /rest/api/3/worklog/updated`** — IDs of worklogs changed since a timestamp, for incremental sync.

## Projects

- **`GET /rest/api/3/project/search`** — Paged project list. Params: `query`, `typeKey`, `categoryId`, `orderBy`, `expand`, `status` (`live`/`archived`/`deleted`). Returns `{values,startAt,maxResults,total,isLast}`.
- **`GET /rest/api/3/project/{keyOrId}`** — One project. Param: `expand=description,lead,issueTypes,url,projectKeys,permissions,insight`.
- **`POST /rest/api/3/project`** — Create. Body: `{"key","name","projectTypeKey":"software"|"business"|"service_desk","projectTemplateKey","leadAccountId","description"}`.
- **`PUT/DELETE /rest/api/3/project/{keyOrId}`** — Update / delete.
- **`GET /rest/api/3/project/{keyOrId}/statuses`** — Statuses per issue type for this project.
- **`GET /rest/api/3/project/{keyOrId}/role`** — Roles; each maps to a URL for members.
- **`GET /rest/api/3/project/{keyOrId}/properties`** — Entity properties.
- **`GET /rest/api/3/project/type`** — Project type keys and descriptions.

## Versions & components

- **`GET /rest/api/3/project/{keyOrId}/versions`** — All versions (unpaged — small lists).
- **`GET /rest/api/3/project/{keyOrId}/version`** — Paged version list.
- **`POST /rest/api/3/version`** — Create. Body: `{"projectId","name","description","startDate","releaseDate","released":false,"archived":false}`.
- **`GET/PUT /rest/api/3/version/{id}`** — One version (DELETE is deprecated).
- **`POST /rest/api/3/version/{id}/removeAndSwap`** — Delete a version (replaces deprecated DELETE).
- **`GET /rest/api/3/version/{id}/relatedIssueCounts`** — Counts by `fixVersion`/`affectedVersion`.
- **`GET /rest/api/3/project/{keyOrId}/components`** — All components.
- **`POST /rest/api/3/component`** — Create. Body: `{"project","name","description","leadAccountId","assigneeType"}`.
- **`GET/PUT/DELETE /rest/api/3/component/{id}`** — One component.

## Boards, sprints, epics (Agile)

All under `/rest/agile/1.0/`. Pagination: `startAt`/`maxResults`, results under `.values` (or
`.issues` for issue lists).

The `GET` issue-list endpoints below (board/backlog/sprint/epic `.../issue`) are deprecated — use
the token-paginated `/rest/software/1.0/` enhanced equivalents instead.

- **`GET /rest/agile/1.0/board`** — Boards. Params: `projectKeyOrId`, `type` (`scrum`/`kanban`/`simple`), `name`.
- **`GET /rest/agile/1.0/board/{id}`** — One board.
- **`GET /rest/agile/1.0/board/{id}/configuration`** — Column mapping, estimation field, swimlanes, filter.
- **`GET /rest/agile/1.0/board/{id}/issue`** — Issues on a board. Params: `jql` (combined with board filter), `fields`, `startAt`.
- **`GET /rest/agile/1.0/board/{id}/backlog`** — Backlog issues (not in a sprint).
- **`GET /rest/agile/1.0/board/{id}/sprint`** — Sprints. Param: `state` (`active`/`future`/`closed`).
- **`GET /rest/agile/1.0/board/{id}/epic`** — Epics. Param: `done`.
- **`GET/PUT/DELETE /rest/agile/1.0/sprint/{id}`** — One sprint. PUT body: `{"state":"active"|"closed","name","startDate","endDate","goal"}`.
- **`POST /rest/agile/1.0/sprint`** — Create. Body: `{"originBoardId","name","startDate","endDate","goal"}`.
- **`GET /rest/agile/1.0/sprint/{id}/issue`** — Issues in a sprint. Params: `jql`, `fields`.
- **`POST /rest/agile/1.0/sprint/{id}/issue`** — Move issues into a sprint. Body: `{"issues":["PROJ-1","PROJ-2"]}`. Max 50.
- **`POST /rest/agile/1.0/backlog/issue`** — Move issues to backlog. Body: `{"issues":[...]}`.
- **`GET /rest/agile/1.0/epic/{idOrKey}`** — One epic.
- **`GET/POST /rest/agile/1.0/epic/{idOrKey}/issue`** — Issues in an epic / move issues into it.
- **`GET/POST /rest/agile/1.0/epic/none/issue`** — Issues without an epic / remove issues from epics.
- **`GET/PUT /rest/agile/1.0/issue/{idOrKey}/estimation`** — Story points. Param: `boardId`. PUT body: `{"value":"5"}`.
- **`PUT /rest/agile/1.0/issue/rank`** — Re-rank. Body: `{"issues":["PROJ-2"],"rankBeforeIssue":"PROJ-1"}`.

## Filters & dashboards

- **`GET /rest/api/3/filter/search`** — Saved filters. Params: `filterName`, `accountId`, `projectId`, `orderBy`.
- **`GET /rest/api/3/filter/{id}`** — One filter (includes `jql`).
- **`POST /rest/api/3/filter`** — Create. Body: `{"name","jql","description","favourite"}`.
- **`GET /rest/api/3/filter/favourite`** — Your favourites.
- **`GET /rest/api/3/dashboard`** — Dashboards. Param: `filter` (`my`/`favourite`).
- **`GET /rest/api/3/dashboard/{id}`** — One dashboard.

## Permissions & groups

- **`GET /rest/api/3/mypermissions`** — Your permissions. Params: `permissions` (comma-sep, required), `projectKey`/`issueKey`.
- **`GET /rest/api/3/permissions`** — All permission keys.
- **`POST /rest/api/3/permissions/check`** — Bulk check. Body: `{"projectPermissions":[{"permissions":["EDIT_ISSUES"],"issues":[10001]}]}`.
- **`GET /rest/api/3/group/member`** — Members of a group. Param: `groupname` or `groupId`.
- **`GET /rest/api/3/groups/picker`** — Group search. Param: `query`.

## Webhooks

- **`GET/POST/DELETE /rest/api/3/webhook`** — Dynamic webhooks (registered by OAuth2/Connect apps; not available to Basic-auth API tokens — use site admin UI for those).
- **`PUT /rest/api/3/webhook/refresh`** — Extend expiry (webhooks auto-expire after 30 days).
- **`GET /rest/api/3/webhook/failed`** — Recent failed deliveries.

## JQL reference

Clauses: `project`, `issuetype`, `status`, `statusCategory`, `priority`, `resolution`, `assignee`,
`reporter`, `creator`, `labels`, `component`, `fixVersion`, `affectedVersion`, `sprint`, `epic` (or
`"Epic Link"`), `parent`, `summary`, `description`, `comment`, `text` (full-text), `created`,
`updated`, `resolved`, `due`, `lastViewed`, `key`, `id`, `watchers`, `votes`, `cf[NNNNN]` or
`"Custom Field Name"`.

Operators: `=`, `!=`, `>`, `>=`, `<`, `<=`, `IN`, `NOT IN`, `~` (contains), `!~`, `IS EMPTY` /
`IS NOT EMPTY`, `WAS`, `WAS IN`, `WAS NOT IN`, `CHANGED`.

Functions: `currentUser()`, `membersOf("group")`, `now()`, `startOfDay()`, `endOfDay()`,
`startOfWeek()`, `startOfMonth()`, `startOfYear()`, `openSprints()`, `closedSprints()`,
`futureSprints()`, `linkedIssues("PROJ-1")`, `issueHistory()`, `watchedIssues()`, `votedIssues()`,
`currentLogin()`, `lastLogin()`, `latestReleasedVersion("PROJ")`, `unreleasedVersions()`,
`earliestUnreleasedVersion("PROJ")`, `parentEpic("PROJ-1")`.

Date math: `-1d`, `-1w`, `-4h`, `2025-06-01`, `"2025/06/01 14:30"`.

`ORDER BY <field> [ASC|DESC], <field> ...`. Logical: `AND`, `OR`, `NOT`, parentheses.

---

## Cross-cutting notes

**Issue keys vs IDs.** Most endpoints accept either `PROJ-123` (key) or the numeric `id`. Keys can
change if an issue is moved between projects; the numeric `id` is stable.

**Custom fields.** All custom fields appear as `customfield_NNNNN`. Get the mapping via
`/rest/api/3/field`. The `id` is stable; the display name isn't.

**Cloud vs Server.** Server/Data Center uses `/rest/api/2/`, Basic auth with username+password or a
PAT (`Authorization: Bearer`), plain-text `description`/comments (wiki markup, not ADF), and `name`
instead of `accountId` for users. This doc targets Cloud.
